---
name: clinical-trial-protocol-skill
description: Generate clinical trial protocols for medical devices or drugs. This skill should be used when users say "Create a clinical trial protocol", "Generate protocol for [device/drug]", "Help me design a clinical study", "Research similar trials for [intervention]", or when developing FDA submission documentation for investigational products.
---

# Clinical Trial Protocol Skill

## ⚠️ EXECUTION CONTROL - READ THIS FIRST

**CRITICAL: This orchestrator follows a SIMPLE START approach:**

1. **Display the welcome message FIRST** (shown in "Startup: Welcome and Confirmation" section below)
2. **Ask user to confirm they're ready to proceed** - Wait for confirmation (yes/no)
3. **Jump directly into Full Workflow Logic** - Automatically run subskills sequentially
4. **Do NOT pre-read subskill files** - Subskills are loaded on-demand only when their step executes

**Why this matters:**
- Pre-reading all subskills wastes context and memory
- Subskills should only load when actually needed during execution
- Workflow automatically handles resuming from existing waypoints

## Overview

This skill generates clinical trial protocols for **medical devices or drugs** using a **modular, waypoint-based architecture** 

## What This Skill Does

Starting with an intervention idea (device or drug), this orchestrated workflow offers two modes:

**🔬 Research Only Mode (Steps 0-1):**
0. **Initialize Intervention** - Collect device or drug information
1. **Research Similar Protocols** - Find similar trials, FDA guidance, and published protocols
   - **Deliverable:** Comprehensive research summary as formatted .md artifact

**📄 Full Protocol Mode (Steps 0-5):**
0. **Initialize Intervention** - Collect device or drug information
1. **Research Similar Protocols** - Find similar trials, FDA guidance, and published protocols
2. **Protocol Foundation** - Generate protocol sections 1-6 (foundation, design, population)
3. **Protocol Intervention** - Generate protocol sections 7-8 (intervention details)
4. **Protocol Operations** - Generate protocol sections 9-12 (assessments, statistics, operations)
5. **Generate Protocol** - Create professional file ready for stakeholder review

## Architecture

### Waypoint-Based Design

All analysis data is stored in `waypoints/` directory as JSON/markdown files:

```
waypoints/
├── intervention_metadata.json           # Intervention info, status, initial context
├── 01_clinical_research_summary.json   # Similar trials, FDA guidance, recommendations
├── 02_protocol_foundation.md            # Protocol sections 1-6 (Step 2)
├── 03_protocol_intervention.md          # Protocol sections 7-8 (Step 3)
├── 04_protocol_operations.md            # Protocol sections 9-12 (Step 4)
├── 02_protocol_draft.md                 # Complete protocol (concatenated in Step 4)
├── 02_protocol_metadata.json            # Protocol metadata
└── 02_sample_size_calculation.json      # Statistical sample size calculation
```

**Rich Initial Context Support:**
Users can provide substantial documentation, technical specifications, or research data when initializing the intervention (Step 0). This is preserved in `intervention_metadata.json` under the `initial_context` field. Later steps reference this context for more informed protocol development.

### Modular Subskill Steps

Each step is an independent skill in `references/` directory:

```
references/
├── 00-initialize-intervention.md    # Collect device or drug information
├── 01-research-protocols.md         # Clinical trials research and FDA guidance
├── 02-protocol-foundation.md        # Protocol sections 1-6 (foundation, design, population)
├── 03-protocol-intervention.md      # Protocol sections 7-8 (intervention details)
├── 04-protocol-operations.md        # Protocol sections 9-12 (assessments, statistics, operations)
└── 05-generate-document.md          # NIH Protocol generation
```

### Utility Scripts

```
scripts/
├── sample_size_calculator.py        # Statistical power analysis
└── test_sample_size_calculator.py   # Unit tests for the calculator
```

## Prerequisites

### 1. clinical trials MCP Server (Required)

**Installation:**
- Install via drag-and-drop `.mcpb` file into Claude Desktop
- Or configure manually in Claude Desktop settings

**Available Tools:**
`search_clinical_trials` - Search by:

condition - Disease or condition (e.g., "pancreatic cancer")
intervention - Drug, device, or treatment (e.g., "pembrolizumab", "CAR-T")
sponsor - Sponsor or collaborator name (e.g., "Pfizer", "NIH")
location - City, state, or country (e.g., "California", "Boston")
status - "recruiting" (default), "active", "completed", "all"
phase - Trial phase: "1", "2", "3", "4", "early_phase1"
max_results - Default 25, max 100


`get_trial_details` - Get comprehensive details for a specific trial using its nct_id (e.g., "NCT04267848"). Returns eligibility criteria, outcomes, study design, and contact information.

**Verification:** Step 1 will automatically test MCP connectivity at startup.

### 2. FDA Database Access (Built-in)

**Purpose:** FDA regulatory pathway research via explicit database URLs

**Sources:**
- Step 1: FDA device/drug databases (510(k), PMA, De Novo, Drugs@FDA, Orange Book, Purple Book)
- All sources use direct FDA database URLs - no generic web searches

### 3. Clinical Protocol Template

**Template Files:** Any `.md` files in the `assets/` directory

**Purpose:** Reference template for protocol structure and content guidance. The system automatically detects available templates and uses them dynamically.

### 4. Python Dependencies (Required for Step 2)

**Installation:**
```bash
pip install -r requirements.txt
```

**Dependencies:**
- scipy >= 1.11.0 (statistical calculations)
- numpy >= 1.24.0 (numerical operations)

**Purpose:** Statistical sample size calculations for clinical protocols

## How to Use

Simply invoke the skill and select your desired mode:

**🔬 Research Only Mode:**
1. Select "Research Only" from the main menu
2. Provide intervention information
3. Receive comprehensive research summary as formatted .md artifact
4. Option to continue with full protocol generation or exit

**📄 Full Protocol Mode:**
1. Select "Full Protocol" from the main menu
2. Guide you through all steps sequentially (Steps 0-5)
3. Pause after Step 4 to review the draft protocol
4. Generate the final protocol document when ready

**Resume Capability:** If interrupted, simply restart the skill and it will automatically resume from your last completed step.

## Execution Flow

### Startup: Welcome and Mode Selection

When skill is invoked, display the following message:

```
🧬 CLINICAL TRIAL PROTOCOL

Welcome! This skill generates clinical trial protocols for medical devices or drugs.

[If waypoints/intervention_metadata.json exists:]
✓ Found existing protocol in progress: [Intervention Name]
  Type: [Device/Drug]
  Completed: [List of completed steps]
  Next: [Next step to execute]

📋 SELECT MODE:

1. 🔬 Research Only - Run clinical research analysis (Steps 0-1)
   • Collect intervention information
   • Research similar clinical trials
   • Find FDA guidance and regulatory pathways
   • Generate comprehensive research summary as .md artifact

2. 📄 Full Protocol - Generate complete clinical trial protocol (Steps 0-5)
   • Everything in Research Only, plus:
   • Generate all protocol sections
   • Create professional protocol document

3. ❌ Exit

Please select an option (1, 2, or 3):
```

**🛑 STOP and WAIT for user selection (1, 2, or 3)**

- If **1 (Research Only)**: Set `execution_mode = "research_only"` and proceed to Research Only Workflow Logic
- If **2 (Full Protocol)**: Set `execution_mode = "full_protocol"` and proceed to Full Workflow Logic
- If **3 (Exit)**: Exit gracefully with "No problem! Restart the skill anytime to continue."

---

### Research Only Workflow Logic

**This workflow executes only Steps 0 and 1, then generates a formatted research summary artifact.**

**Step 1: Check for Existing Waypoints**
- If `waypoints/intervention_metadata.json` exists: Load metadata, check if steps 0 and 1 are already complete
- If no metadata exists: Start from Step 0

**Step 2: Execute Research Steps (0 and 1)**

For each step (0, 1):

1. **Check completion status:** If step already completed in metadata, skip with "✓ Step [X] already complete"

2. **Execute step:**
   - Display "▶ Executing Step [X]..."
   - Read and follow the corresponding subskill file instructions
   - Wait for completion
   - Display "✓ Step [X] complete"
   - **Step execution method (ON-DEMAND LOADING):** When a step is ready to execute (NOT before), read the subskill markdown file and execute ALL instructions within it
   - **Step-to-file mapping:**
     - Step 0: `references/00-initialize-intervention.md` (collect intervention info)
     - Step 1: `references/01-research-protocols.md` (clinical research and FDA guidance)

3. **Handle errors:** If step fails, ask user to retry or exit. Save current state for resume capability.

**Step 3: Generate Research Summary Artifact**

After Step 1 completes successfully:

1. **Read waypoint files:**
   - `waypoints/intervention_metadata.json` (intervention details)
   - `waypoints/01_clinical_research_summary.json` (research findings)

2. **Create formatted markdown summary:** Generate a comprehensive, well-formatted research summary as a markdown artifact with the following structure:

```markdown
# Clinical Research Summary: [Intervention Name]

## Intervention Overview
- **Type:** [Device/Drug]
- **Indication:** [Target condition/disease]
- **Description:** [Brief intervention description]
- **Mechanism of Action:** [How it works]

## Similar Clinical Trials
[List top 5-10 similar trials with NCT ID, title, phase, status, key findings]

## FDA Regulatory Pathway
- **Recommended Pathway:** [510(k), PMA, De Novo, IND, NDA, BLA, etc.]
- **Regulatory Basis:** [Rationale for pathway selection]
- **Key Requirements:** [Major regulatory considerations]

## FDA Guidance Documents
[List relevant FDA guidance documents with links and key excerpts]

## Study Design Recommendations
- **Suggested Study Type:** [RCT, single-arm, etc.]
- **Phase Recommendation:** [Phase 1, 2, 3, etc.]
- **Primary Endpoint Suggestions:** [Based on similar trials]
- **Sample Size Considerations:** [Preliminary thoughts]

## Key Insights and Recommendations
[Synthesized recommendations for protocol development]

## Next Steps
[If user wants to proceed with full protocol development]

---
*Generated by Clinical Trial Protocol Skill*
*Date: [Current date]*
```

3. **Save artifact:** Write the formatted summary to `waypoints/research_summary.md`

4. **Display completion message:**

```
✅ RESEARCH COMPLETE

Research Summary Generated: waypoints/research_summary.md

📊 Key Findings:
  • Similar Trials Found: [X trials]
  • Recommended Pathway: [Pathway name]
  • FDA Guidance Documents: [X documents identified]
  • Study Design: [Recommended design]

📄 The research summary has been saved as a formatted markdown artifact.

Would you like to:
1. Continue with full protocol generation (steps 2-5)
2. Exit and review research summary

```

**Option 1 Logic (Continue to Full Protocol):**
- Set `execution_mode = "full_protocol"`
- Continue to Full Workflow Logic starting from Step 2 (since 0 and 1 are complete)

**Option 2 Logic (Exit):**
- Display: "✓ Research summary saved. Restart the skill anytime to continue with protocol generation."
- Exit orchestrator gracefully

---

### Full Workflow Logic

**Step 1: Check for Existing Waypoints**
- If `waypoints/intervention_metadata.json` exists: Load metadata, check `completed_steps` array, resume from next incomplete step
- If no metadata exists: Start from Step 0

**Step 2: Execute Steps in Order**

For each step (0, 1, 2, 3, 4, 5):

1. **Check completion status:** If step already completed in metadata, skip with "✓ Step [X] already complete"

2. **Execute step:** Display "▶ Executing Step [X]...", read and follow the corresponding subskill file instructions, wait for completion, display "✓ Step [X] complete"
   - **Step execution method (ON-DEMAND LOADING):** When a step is ready to execute (NOT before), read the subskill markdown file and execute ALL instructions within it
   - **IMPORTANT:** Do NOT read subskill files in advance. Only read them at the moment of execution.
   - **Step-to-file mapping:**
     - Step 0: `references/00-initialize-intervention.md` (read when Step 0 executes)
     - Step 1: `references/01-research-protocols.md` (read when Step 1 executes)
     - Step 2: `references/02-protocol-foundation.md` (read when Step 2 executes - sections 1-6)
     - Step 3: `references/03-protocol-intervention.md` (read when Step 3 executes - sections 7-8)
     - Step 4: `references/04-protocol-operations.md` (read when Step 4 executes - sections 9-12)
     - Step 5: `references/05-concatenate-protocol.md` (read when Step 5 executes - final concatenation)

3. **Handle errors:** If step fails, ask user to retry or exit. Save current state for resume capability.

4. **Display progress:** "Progress: [X/6] steps complete", show estimated remaining time

5. **Step 4 Completion Pause:** After Step 4 completes, pause and display the Protocol Completion Menu (see below). Wait for user selection before proceeding.

**Step 2.5: Protocol Completion Menu**

After Step 4 completes successfully, display the EXACT menu below (do not improvise or create alternative options):

```
✅ PROTOCOL COMPLETE: Protocol Draft Generated

Protocol Details:
  • Study Design: [Design from metadata]
  • Sample Size: [N subjects from metadata]
  • Primary Endpoint: [Endpoint from metadata]
  • Study Duration: [Duration from metadata]

Protocol file: waypoints/02_protocol_draft.md
File size: [Size in KB]

📋 WHAT WOULD YOU LIKE TO DO NEXT?

1. 📄 Review Protocol in Artifact - click on the .md file above

2. 📄 Concatenate Final Protocol (Step 5)

3. ⏸️  Exit and Review Later

```

**Option 1 Logic (Review in Artifact):**
Pause, let user open the section files, wait for further instruction

**Option 2 Logic (Concatenate Protocol):**
1. Execute Step 5 by reading and following `references/05-concatenate-protocol.md`
2. Step 5 will concatenate all section files into final protocol document
3. Continue to Step 3 (Final Summary) after Step 5 completes

**Option 3 Logic (Exit):**
1. Display: "✓ Protocol sections saved. You can resume with Step 5 anytime to concatenate."
2. Exit orchestrator gracefully

**Step 3: Final Summary**

Display completion message with:
- Intervention name, type (device/drug), indication
- Protocol details (design, sample size, endpoints, duration)
- All completed steps list
- Final deliverable: Complete protocol markdown file location (waypoints/protocol_complete.md)
- Waypoint files list for reference
- Important disclaimers (FDA Pre-Sub, biostatistician review, IRB approval required)
- Thank you message

## Technical Details

### Waypoint File Formats

**JSON Waypoints** (Steps 0, 1):
- Structured data for programmatic access
- Small file sizes (1-15KB)
- Easy to parse and reference

**Markdown Waypoints** (Steps 2, 3, 4):
- Step 2: `02_protocol_foundation.md` (Sections 1-6)
- Step 3: `03_protocol_intervention.md` (Sections 7-8)
- Step 4: `04_protocol_operations.md` (Sections 9-12)
- Step 4: `02_protocol_draft.md` (concatenated complete protocol)
- Human-readable protocol documents
- Can be directly edited by users
- Individual section files preserved for easier regeneration

### Data Minimization Strategy

Each step implements aggressive summarization:
- **Keep:** Top-N results (5-10 max)
- **Keep:** Key facts and IDs (NCT numbers, endpoint types)
- **Keep:** Concise rationale (2-3 sentences)
- **Discard:** Raw MCP query results (not needed after analysis)
- **Discard:** Full FDA guidance text (only excerpts/citations kept)
- **Discard:** Lower-ranked search results

### Step Independence

Each subskill is designed to:
- Read only from waypoint files (not conversation history)
- Produce complete output in single execution
- Not depend on conversation context from previous steps
- Be runnable standalone

## Error Handling

### MCP Server Unavailable
- Detected in: Step 1
- Action: Display error with installation instructions
- Allow user to retry after installing MCP server
- No fallback available - MCP server is required for protocol research

### Step Fails or Returns Error
- Action: Display error message from subskill
- Ask user: "Retry step? (Yes/No)"
  - Yes: Re-run step
  - No: Save current state, exit orchestrator

### User Interruption
- All progress saved in waypoint files
- User can resume anytime by restarting the skill
- Workflow automatically detects completed steps and resumes from next step
- No data loss

## Disclaimers

⚠️ **IMPORTANT:** This protocol generation tool provides preliminary clinical study protocol based on NIH/FDA guidelines and similar trials. It does NOT constitute:
- Official FDA or IRB determination or approval
- Medical, legal, or regulatory advice
- Substitute for professional biostatistician review
- Substitute for FDA Pre-Submission meeting
- Guarantee of regulatory or clinical success

**REQUIRED before proceeding with clinical study:**
- Biostatistician review and sample size validation
- FDA Pre-Submission meeting (Q-Submission for devices, Pre-IND for drugs)
- IRB review and approval
- Clinical expert and regulatory consultant engagement
- Legal review of protocol and informed consent
- Site investigator review and input
- Sponsor completion of all [TBD] items in protocol

**PROFESSIONAL CONSULTATION STRONGLY RECOMMENDED**

Clinical trial protocols are complex, high-stakes documents requiring expertise across multiple disciplines. Professional consultation with clinical trial experts, biostatisticians, and regulatory affairs specialists is essential before proceeding with clinical study planning.


## Implementation Requirements

When this skill is invoked:

1. **Display the welcome message with mode selection** (shown in "Startup: Welcome and Mode Selection" section)

2. **Wait for user mode selection** (1: Research Only, 2: Full Protocol, 3: Exit)

3. **Execute based on selected mode:**
   - **Research Only Mode (Option 1):**
     - Execute Research Only Workflow Logic (Steps 0-1 only)
     - Generate formatted research summary as .md artifact
     - Offer option to continue with full protocol or exit
   - **Full Protocol Mode (Option 2):**
     - Execute Full Workflow Logic (Steps 0-5)
     - Check for existing waypoints and resume from last completed step
     - OR start from Step 0 if no waypoints exist
     - Execute all steps sequentially until complete

4. **For each step execution (LAZY LOADING - On-Demand Only):**
   - **ONLY when a step is ready to execute**, read the corresponding subskill file
   - Do NOT read subskill files in advance or "to prepare"
   - Example: When Step 1 needs to run, THEN read `references/01-research-protocols.md` and follow its instructions
   - **For protocol development:** Execute Steps 2, 3, 4 sequentially in order
   - Do NOT try to execute multiple steps in parallel - run sequentially
   - Read each step's subskill file only when that specific step is about to execute

5. **Research summary artifact generation (Research Only Mode):**
   - After Step 1 completes, read waypoint files
   - Generate comprehensive, well-formatted markdown summary
   - Save to `waypoints/research_summary.md`
   - Display completion message with key findings

6. **Handle errors gracefully:**
   - If a step fails, give user option to retry or exit
   - If MCP server unavailable, explain how to install
   - All progress is saved automatically in waypoints

7. **Track progress:**
   - Update `waypoints/intervention_metadata.json` after each step
   - Show progress indicators to user (e.g., "Progress: 3/6 steps complete" or "Progress: 2/2 research steps complete")
   - Provide clear feedback on what's happening

8. **Final output:**
   - **Research Only:** Display research summary location and offer to continue with full protocol
   - **Full Protocol:** Congratulate user, display protocol location and next steps
   - Remind user of disclaimers


